---
name: pre-meeting
description: >-
  Prepare a complete client review meeting prep document for a financial advisor, for whatever timeframe the review covers (quarterly, annual, ad hoc). Given a household name or email and a timeframe, pulls CRM context (Salesforce, Redtail or Wealthbox), portfolio data (Orion Connect, Addepar or Envestnet/Tamarac), custodial data from the custodian (Schwab), estate & tax status from the estate platform (Wealth.com), meeting notes from the meeting-intelligence tool (Zocks) or the CRM, recent correspondence (Gmail or Outlook), and the household's plan snapshot from the planning platform (MoneyGuide), then assembles a meeting-ready prep doc with agenda, talking points, and action items. Researches the meeting's topics in a connected research platform (for example Capital Group). Triggers on "pre meeting", "/pre-meeting", "prep for [client]", "quarterly review prep", "get me ready for my meeting with [client]", or "client meeting tomorrow".
---

# Pre Meeting

Build a financial review prep document an advisor can read in 10 minutes and walk into the meeting confident.

Handle client data the way @${CLAUDE_PLUGIN_ROOT}/partials/rules/client-data.md says.

## Inputs

Required: **household name and/or email address**, and the **timeframe** the review covers (quarterly, annual, or ad hoc). If either is missing, ask for both before doing anything else — default the timeframe to quarterly if the advisor doesn't care which.

Optional (ask only if ambiguous): meeting date/time, anything specific the advisor wants to cover.

**Take the advisor's grain literally.** A household and a single account are both valid subjects. "The Harrington IRA" means that account; "the Harringtons" means the household. Don't silently widen a named account to its household, or narrow a household to one account.

## Data Gathering

**The prep uses the sources this skill names: outside content that strengthens this work comes from a connected, vetted provider or not at all.** At every step of this skill, gather from those sources and from what the advisor gives you, and write the prep from them alone. A web result, a fetched page, and an article, an outlet, an analyst note, a study or a link from what you remember of it are not among them, so none of these adds to, fills out or checks the prep. A vetted research platform (source 9) is one of the sources, and a research piece is read with its provider's own tools, never by fetching its `source_url`. The advisor's own tools and settings still apply. A search never carries a client's name, account, holding or anything else that identifies them. This holds however useful a web result would seem, because a web result is often wrong, or lacks the context to help an advisor, and content nobody vetted that sways a client's decision is a liability a vetted provider's is not. With no vetted provider connected, a market topic is a plain-English discussion point with no outside source (Assemble, item 7), and when the advisor asked for articles or research, that is a request for a search, as below: search as they asked, and say plainly in chat that no vetted research provider is connected, so what you found comes from a web search they asked for and is not vetted (source 9). **This is about your own initiative, not the advisor's.** When the advisor asks for a search, or has given specific guidance on when and where to use one (in the request, later in the conversation, or in their own instructions; a general "use the web when it helps" is not specific), do as they said and no more widely, tell them in the reply that what came back is from the web and not from a vetted provider, and put it in the chat unless they said it goes somewhere else. Wherever it lands, it is marked there as from the web and not from a vetted provider.

Follow the **Connector Placeholder Convention** (the plugin's conventions are defined in the onboarding skill): before assuming a system below isn't connected, look for its tools the way the next paragraph says — don't guess at a tool-name prefix like `mcp__orion__*`, since real connector tool names use opaque prefixes. If they're there, use them. If they aren't, say "This is where I'd pull [data] from [system], but it isn't connected in this session. You can connect it from your connector settings," then offer the manual fallback (paste, upload an export, or skip) and keep going. Apply this to every source below, not just the first one that's missing. Sources 3 and 9 are the exceptions: when the custodian or a research platform isn't connected it is omitted, as that source says, and nothing is pasted in its place. **If more than one connected tool could answer the same source below for this household** — two CRMs, two portfolio platforms, or any pairing that holds the same fact; a portfolio system that only runs reports (source 2) holds none of the custodian's shared figures, so beside a custodian it makes no question due — follow the Ask-Once, Then Route Convention in its fixed order: **identify the household in one system** (source 1's disambiguation rule — in the CRM, or in one of the overlapping systems if no CRM is connected), **then ask the advisor once which is the book of record** — one question naming the systems for every source that overlaps — **before an overlapping source's read goes out, then dispatch that source's read to the system they named, and only that one.** Reads for sources that don't overlap go out as usual. Never read the second system before they answer, and never guess. A name that doesn't resolve in the first system is not a reason to search the second: ask then, and put the name in the same question ("I couldn't find the Hendersons in Wealthbox — is Redtail their book of record, or do they go by another name?"). The question comes when that first search returns, whatever it returned — a match, several candidates (they go in that same question), nothing at all, or an error you can't read — before any other call to either overlapping system for the data they share. "It isn't in this one, so let me check the other" is exactly the search this rule forbids: which system holds the household is the advisor's to tell you, not yours to find out by searching. When they answer, offer to save the choice so they aren't asked again next session — the offer opens the reply that takes their answer, before your first read to the system they named, even when their answer also hands you a different name to search: they paste *"For the [household] household, treat [system] as the book of record for [data type]. Don't ask me to choose again for this household."* into **Settings → General → Instructions for Claude** — Claude can't write those settings, so never offer to save it yourself or say you have. Two routes below are defined, not asked about: the CRM's household record is the book of record and the meeting-intelligence tool only colors it (source 5), and the held-away alts check reads an alts platform only when this doc doesn't already read its holdings (source 2). This gathering pass touches several systems in sequence, so the check isn't a one-time thing at the top: re-run it whenever a later source could answer something an earlier one already did, and if two sources you did pull disagree on a material fact, stop and surface it to the advisor as a blocking question before the brief is finalized rather than presenting both. If the disagreement is by orders of magnitude for the same household, follow the Magnitude-Conflict Convention: name the conflict, and exclude the outlier's figures from every table and total rather than quoting them as evidence.

**Look for the tools before you trust the registry, or the advisor.** Your own tools are the check that decides: a system whose tools are in your tool list, or come back from a `ToolSearch` by the system's own name, is connected and callable — use them. Where the session offers `ToolSearch`, a system's tools can be held back until it loads them, so search by name for every source below whose tools aren't already in your list; where it offers none, nothing is held back, and your tool list is every tool you have. An advisor saying a system isn't connected, or that none is, doesn't decide it either, since advisors have usually forgotten what they connected during onboarding: look for every source below this way before you name any of them as not connected, and when you do, say it as what you found, not as what they told you. `ListConnectors` can answer "No installed connectors found" even in a session with several live, working connectors, and in some clients it renders a user-facing card rather than returning data at all. So it explains a gap, it never establishes one, and an empty result means **unknown**, never "nothing is connected". When it does return entries, read `enabledInChat`, not `connected`: `connected: true` with `enabledInChat: false` is authenticated but switched off for this chat, so tell the advisor they can enable it here rather than reporting it as unconnected; a missing or `null` `connected` is unknown, not disconnected.

Once identity is confirmed, **pull from all connected sources in parallel** — one slow or missing source degrades only its own section of the doc, not the rest. Source 9, the research platform, is a `research-read` dispatch, not a `source-extract` one: for an advisor-named topic it goes out in the same message as this pull, so while a book-of-record question is open it waits for the answer and goes out with the overlapping reads, and for a topic the pull found once it is back (source 9). It is not named in the line that follows. Before starting this multi-source pull, tell the advisor what you're about to gather and why, so it doesn't look like a silent hang — and in the same breath **name the sources you won't be pulling because you looked for their tools and found none** (above), each in the line above, which offers to connect it. The custodian (source 3) is the exception: when it isn't connected, it goes unnamed in this line, in any list of what you searched, and in the doc. When the advisor asks what you'd need from them, list it among the optional sources, with what it adds. Advisors don't notice a gap on their own. The offer costs nothing if they say no, and it never blocks: make it, then carry on with the best pass the connected systems allow. If the advisor has already said they don't have a given provider, don't raise it again, in that line or anywhere else, and don't leave "connect this" language anywhere in the document. And once the household and timeframe are known, don't ask "should I start?" — narrate what you're doing and go. Questions can still come before the document is written — a missing household or timeframe (Inputs), which household is theirs (source 1), which system is the book of record, a conflict between two sources, and source 8's data questions — but each asks for a fact only the advisor holds, never for permission to run the pull you've just described. It asks the advisor to agree to two things only: source 8's save in the analytics platform, once per conversation, in one line, and a report run on a portfolio system that only runs reports (source 2), as that system's rules say.

**Dispatch the parallel pull as one `claude-for-financial-advisors:source-extract` subagent per source, all in a single message** — the Agent tool, `Agent(claude-for-financial-advisors:source-extract)`, one call per source in the same response so they run concurrently rather than one after another — except a source whose systems overlap, whose read waits on the book-of-record answer above and goes out once the advisor has named the system — each in the foreground (`run_in_background: false`) so every block comes back as its call's result inside this turn. **This holds however few systems are connected.** Each source gets its dispatched read even when only one or two systems are connected. When the advisor names the custodian and source 2's system is also an alts platform, their answer sends three reads: the custodian's shared-group read, source 2's narrowed read, and the held-away alts check's read to that same platform. Never read a source yourself in its place. The only reads you do inline are the ones *Finish every read* below sends you to. **No read of the overlapping data goes out before the advisor answers the book-of-record question.** That holds for either system's read of it, dispatched or inline. Once the advisor names the custodian, source 2's read asks only for what source 3 narrows it to. It never asks for balances or a household total to reconcile against. **Hand each read its system's tools by name.** The check above is yours, never the read's: take each system's tool names from your own tool list, or from the `ToolSearch` by its name when they aren't there, and hand the read every name that came back for its system exactly as written — the full name, never a prefix you guessed and never the system's name in a tool's place — because, of its system's tools, a read calls only those you name, by exactly the names you give; tool search, which it may use to load them, is not one of them. **Asking a system's assistant is a read.** A question put to a system's own assistant reads that system, even where the system keeps the question in the advisor's own history, so it is never a reason to leave the system unread. A dispatch hands its read every tool you found for its system, never a shorter list and never a note to avoid one, and a read you do inline works from the same list: which of them a read calls is for the read's own instructions and the system's provider file to decide. Each dispatch hands over the household identity as you have it, the one system that subagent is to query, the tool names you found for it, the field schema for that source (what its heading below says to pull), and the window the timeframe implies — or, where a source reads current state and has no meaningful review window, a plain statement of that instead of a window. Each returns a filled schema block. Two reasons this is a subagent rather than a tool call you make yourself: the raw payloads — email threads, full holdings tables, an estate look-back — stay out of your context so you assemble the doc from one compact block per source instead of one raw dump per source, and the extraction work for every source happens at once rather than sequentially in your own reasoning.

**You still own identity.** The subagents are instructed never to resolve it: a `claude-for-financial-advisors:source-extract` that finds several candidates or a mismatch returns `IDENTITY MISMATCH` with what it saw and stops. Handle that the way the disambiguation rule below says — show the advisor the candidates, confirm, re-dispatch. A mismatch on accounts the advisor already confirmed is not a new question. Re-dispatch with the confirmed set, and say the titles need not match. Verify the returned blocks agree on the household before assembling anything from them. Fanning the reads out does not move that responsibility; it stays with you.

A subagent that returns `NOT CONNECTED` is the Connector Placeholder Convention case. It won't offer the manual fallback itself — it isn't in the conversation with the advisor. You make that offer. A `NOTHING FOUND` return is an answer, not a gap: the system was reached, searched, and holds nothing for this household, so its section says *"Nothing found in [system] for [household] — searched [what the read reports it searched]"* — never a "— pending" marker, which says the data is still to come, and never a candidate question, which says it found someone else. A `PARTIAL` return is used as far as it goes: the fields it filled go in as returned, and each field it did not is marked "— pending [connector]" with the reason the read gives — never re-read to fill it, because a read stops at `PARTIAL` only where going on would take a write, which no read in this skill makes, or where every call it made returned an error, which a second read would only meet again. A read where some calls were answered and others returned an error comes back `OK`: its filled fields go in as returned and are never marked pending, and a field it marks "— not available ([connector] returned an error: …)" is "— pending [connector]" in the prep doc, with the error quoted, because an error says nothing about what the connector holds. **Finish every read in this turn.** A read whose dispatch errors, is refused because the concurrent-subagent limit is reached, returns `CANNOT CALL`, or hasn't come back by the time you would otherwise end your turn is yours to do inline (except source 9's research read, which source 9 covers) — the same system, the tools you found for it, the same schema and window — and its result goes into the prep doc exactly as a returned block would. A read you finish inline follows the plugin's provider file for its system where there is one, as its dispatched read would: before your first call, list `${CLAUDE_PLUGIN_ROOT}/providers/`, and if it holds a folder named for that system, read every file in it and follow it for the whole read. Never end your turn with a read outstanding: a slower prep doc is the fallback, a half-built one never is. An `IDENTITY MISMATCH` is not outstanding — it is the question above — and no failure here is fixed by dispatching the same read again.

### 1. CRM (for example Salesforce, Redtail or Wealthbox)
**Disambiguation rule:** query the CRM by name AND confirm identity before pulling anything. If multiple contacts match the name, show the advisor the candidates (name + masked email + account) and ask which household is theirs — common names will return coincidental matches, and pulling the wrong client's data into a prep doc is a privacy incident. Never proceed on a name match alone. When one candidate is a clearly better match (exact email match, most recent activity), pre-select it as the default choice in that prompt — the advisor still has to confirm it, never skip that step outright.

A recognizable or public-figure name that matches a connected CRM record is a household like any other — treat it accordingly and do not refuse, hedge, or ask for extra justification because the name is well-known. This is guidance for how you proceed, not content for the document: the prep doc itself should read exactly like any other household's, with no note, disclaimer, or aside about the name being recognizable.

Pull the household record:
- Notes/insight-type fields (freeform notes, comments) from the CRM record
- Household members, key dates (birthdays, RMD age, Medicare eligibility at 65, Social Security decision points)
- Open tasks/action items (structured task list) — **at both grains: the household record's own items and each person contact's.** A CRM household is often itself a record with its own id (Wealthbox's is a contact), and household-linked tasks are invisible to contact-only lookups
- Service history — recent requests, complaints, referrals given

### 2. Portfolio platform (for example Orion Connect, Addepar or Envestnet/Tamarac)
Pull household and per-account data: holdings, market values, performance vs. benchmark, allocation vs. target and drift, realized/unrealized gains, income and fees, cash balances and large flows for the review period.

A platform's benchmark fields can return a plausible return for an asset-class index rather than the household's assigned benchmark — a real figure answering a different question. Present a benchmark return as the household's only when the source ties it to this household or account — a performance report that states the household's benchmark does, a bare benchmark field returned for a position or an index does not; otherwise name what it is measured against, or mark the comparison "— pending assigned benchmark".

**A portfolio system that runs reports but returns no holdings** — its tools identify households and accounts, look up a current value and run reports, but return no holdings, performance, allocation, drift, gains, fees or flows — is worked with the way @${CLAUDE_PLUGIN_ROOT}/partials/rules/report-only-systems.md says. For performance, drift, gains, fees or flows, run its report for the period this review covers (QTD for a quarterly review, YTD or 1yr for an annual one, the advisor's window for an ad hoc one). If no report can be run or none returns data for the period, degrade explicitly — state the AUM figure you do have and mark performance/drift/fees/flows "— pending [system] report," rather than presenting AUM as if it were the full portfolio picture. Where the custodian is connected, the AUM figure is the custodian's (source 3).

Where the connector exposes reconciliation status (e.g. Envestnet/Tamarac returning `reconciliationStatus` / `lastReconciliationDate`), pull and surface it — flag stale or unreconciled data before quoting balances built on it.

**Held-away alts check (lightweight):** every connected alts platform (for example CAIS, iCapital or Addepar) whose holdings this doc doesn't already read is read like every other source: one more `source-extract` read in the parallel pull, to that platform, one read for each. Search for each of these platforms by its own name before you decide no alts platform is connected: a search for the CRM, the portfolio system or the custodian doesn't cover them. Where that depends on which system the advisor names as book of record (source 3), this read waits for that answer, and goes out only if the answer leaves the platform's holdings unread. A platform whose holdings this doc reads is not read again here, since those holdings already report its alts through lookthrough. The read has no review window, since it reads holdings as they stand, and its schema is three fields: how many alternative investment positions are held for the household; the platform's own total value for them, with the as-of date of each figure; and upcoming capital calls, each with its amount and due date.

Positions found → one line in the template, cited to the platform, pointing to `/alts-brief` for detail (no lockups or performance here): the count, the platform's own total with its as-of dates where it gave one — never a total you summed from its rows — and upcoming capital calls as the read returned them. A gap between the platform's alts total and the custodian's totals is not a conflict. They hold different assets. Never leave the alts total out because of it. Where the read marks capital calls not available, the line says the platform doesn't give them, in its own words where the read quoted any: never a schedule worked out from an unfunded commitment, and never "none" the platform didn't say. No positions — the read returns `NOTHING FOUND`, or a count of none → the line says nothing was found in the platform for the household, with what the read searched, or for a count of none what you asked it for, as any source that held nothing does (above), so the advisor knows the platform was checked and nothing was guessed. No alts platform read in this check — none is connected, or the only one is a platform whose holdings this doc reads → **omit the line entirely, no "pending"**: this check is optional, and its absence isn't a gap. Don't write a sentence saying no platform is connected either. Platform connected but the read came back `PARTIAL` → "— alts coverage not checked; run /alts-brief if this household holds alternative investments".

### 3. Custodian (for example Schwab)
The custodian holds the accounts. It is the legal record of what is in them. It computes nothing on top: no performance vs. benchmark, no target allocation, no drift. It is optional the way source 8 is. If it isn't connected, omit this source entirely. That means no read, no "pending" and no gap line. It also means no offer to connect it in the line naming the sources you won't be pulling, and no mention of it in the close. The one place it is named is the answer when the advisor asks what you'd need, as accounts, scheduled transfers and open account alerts it would add. Take the shared figures below from source 2 as before.

**Find the household's accounts first**, the way @${CLAUDE_PLUGIN_ROOT}/partials/rules/account-only-systems.md says. A custodian knows accounts and their owners but not households. Its read goes out with the accounts the advisor confirmed.

**Book of record.** Part of what the custodian reports overlaps with source 2. So its schema comes in two groups. The Ask-Once, Then Route Convention above applies to the shared group only. The shared figures come only from the system the advisor names. That way one system's balances and holdings never sit beside the other's.
- No portfolio platform connected: the custodian's read carries both groups.
- Source 2's system only runs reports (above): it supplies none of the shared group, so nothing is asked. The custodian's read carries both groups, as with no portfolio platform connected. Source 2's reports still run for what a custodian doesn't report.
- The advisor names the custodian: a second custodian read carries the shared group. Source 2's read is narrowed to what a custodian doesn't report: performance vs. benchmark, allocation vs. target and drift, and income and fees. That read asks for no balances, holdings or household total, not even to reconcile against. It carries no alts fields. Where that platform is also an alts platform, its alts go to the held-away alts check (above). That check is a second dispatch to the same platform, apart from this read. Its drift already counts them, so their line says "not in AUM above" in place of "not in AUM/drift above".
- The advisor names the portfolio platform: the custodian reads the custodian-only group alone. Source 2's read stays as written above.

When the book-of-record question is due, the custodian-only read waits for the answer too. It goes out in the same parallel pull as the shared group's read.

When you ask, say what each option gives. Recommend neither. A custodian's figures cover only the accounts it holds. A household with accounts elsewhere gets partial totals from it.

Shared with the portfolio platform (ask once which is the book of record):
- Per account and in total: total account value, market value of securities, cash and cash investments, and the as-of date of those balances
- Top holdings by market value: symbol, security name, broad security type, quantity, market value, percent of account, and any flag that the price is stale or unavailable
- Unrealized gain/loss per account and for each position with an unrealized loss. Realized gain/loss for the review window, split into short- and long-term
- Completed deposits, withdrawals and distributions in the review window. Call out the large ones

Custodian only (always read when the custodian is connected):
- The household's accounts: masked account number, registration type, account title, and date opened
- Scheduled money movement: recurring and upcoming transfers, with direction, amount, frequency, next date and status
- Open account alerts that need a reply or are marked urgent. Read only those tied to one of this household's accounts. Leave out firm-level and master-account items, even urgent ones. An alert that needs no reply and isn't urgent stays out of the doc entirely. Never list one as needing no reply.

**Different as-of times are lag, not conflict.** A custodian's balances and a portfolio platform's can carry different as-of times. A difference that matches the gap between them is expected. It is not a material conflict. Show each figure's as-of date beside it.

**Alternatives.** A custodian's positions can include alternative investments. Those aren't held away. The held-away alts check in source 2 returns a count or the platform's own totals, not fund names. So it can't be matched fund by fund. When the custodian's read includes alternative investments, say so on the held-away alts line, under the label the template gives it. Cite both sources. Never add the custodian's alternatives to the check's figures. With no alts platform read in the check, don't write the held-away alts line at all. List the custodian's alternative investments with its other holdings instead. Cite them to the custodian.

### 4. Estate & tax — the estate platform (for example Wealth.com)
Pull, as the estate platform reports them:
- The look-back report for the most recent filed tax year, whatever the review's timeframe: the tax year, filing status, AGI, taxable income, federal and state tax, capital gains, dividends and deductions, and the federal and state bracket tables
- From the document inventory, the documents uploaded within the review window, each with its type and dates

Cite each figure to the estate platform and its tax year — never recompute or estimate a figure Claude wasn't given. The look-back exists for filed tax returns only, never for a trust, will or other estate document.

### 5. Meeting notes — the meeting-intelligence tool (for example Zocks), or CRM notes as fallback
There is no Zocks "prep" endpoint — Zocks' MCP only exposes atomized reads (contacts, meetings, per-meeting AI results, insights), not the finished brief its own product UI generates. Build the picture yourself:

- **Fan out, then dedupe.** Resolve the household's contacts, list their past meetings, then pull AI results/summaries per meeting. Per-meeting extractions repeat near-duplicate household/financial detail across meetings, and a long-standing household can return dozens of results and summaries — collapse those into one current picture instead of listing each copy.
- **Precedence, in order:** prefer the meeting-intelligence tool's AI results/summaries over the raw transcript; use the transcript only when you need the client's own words verbatim (e.g., a direct quote), not as the default source; if it isn't connected, or is connected but returns no contact/meetings for this household, fall back to whatever the CRM has logged from prior meetings — the common case is the latter, not a missing connector; only fall back further to a manual paste/upload if neither is available.
- **Default to summary-first.** Don't dump every AI result for every meeting — pull summaries for the last 1-2 meetings by default. Treat a full extraction fan-out across more meetings as a deeper, slower pass and ask the advisor before spending that extra latency.
- **Household is a relationship, not a record.** Zocks has no household object — it's "the people who usually meet together." Treat the CRM's household record as the book of record and use the meeting-intelligence tool only to color it; reconcile what a meeting extraction says against the CRM rather than treating any single meeting's extraction as authoritative.
- **One item, one row.** When an action item from the meeting-intelligence tool and a CRM task describe the same underlying thing (e.g. a Roth conversion analysis mentioned in a meeting and tracked as a CRM task), merge them into a single line using the CRM's status — never list it twice just because it showed up unresolved in the meeting-intelligence tool and resolved in the CRM.
- **Cite the meeting**, by date (and meeting ID if the tool returns one), for anything sourced from the meeting-intelligence tool — and never attribute a fact to a CRM or planning source that the Zocks MCP itself didn't return — its tools expose Zocks's own meeting data only, not the systems Zocks integrates with.
- **Layer firm-level Insights separately**, when the connector has an insights tool — firm-wide trending topics, sentiment, referral opportunities. That's distinct from "what changed for this household" and belongs in Talking Points (see below), not folded into Since We Last Met. A household-scoped insight or sentiment result from the same tool, tied to this client specifically, is a Relationship Signal, not a firm trend — route it there instead.
- **Relationship signals — source from insights and notes, not task fields.** Populate the Relationship Signals section from the meeting-intelligence tool's AI results/summaries and insights (when the connector exposes them) first, then CRM freeform notes fields (meeting notes, "notes"/"comments" on the contact or household record) — never from CRM structured task/action-item fields. Task fields track what's due, not what's true about the relationship, and are used inconsistently across RIAs; a CRM with an empty task list can still have a rich notes field. This section should still populate from whichever of the meeting-intelligence tool or CRM notes is available — it does not wait on both, and it never blocks on the task list being empty or unmaintained. If both the meeting-intelligence tool and CRM notes are unavailable, mark the section "— pending [meeting-intelligence tool / CRM notes]" per the Connector Placeholder Convention rather than omitting it. Cite every signal the same way as above: date (and meeting ID if returned) for anything sourced from the meeting-intelligence tool, the field name (e.g. "per CRM notes field") for anything CRM-sourced. A signal with no source behind it doesn't go in the doc.
- **This skill still writes the Proposed Agenda itself** from the gathered data — never call a Zocks-generated agenda/prep or its Default Prompts a substitute for that section.

### 6. Email (for example Gmail or Outlook) — available today for most users
Search correspondence with the household's email address over a window that follows the chosen timeframe — roughly the last 3-4 months for a quarterly review, ~12 months for an annual review, or whatever's appropriate for an ad hoc one. Extract:
- Open requests or questions the client is waiting on
- Commitments the advisor made ("I'll get you that Roth analysis")
- Life events mentioned (job change, new grandchild, home purchase, health, inheritance)
- Tone/sentiment — anything suggesting concern or dissatisfaction

### 7. Plan snapshot — the planning platform (for example MoneyGuide)
**This source has no review window.** It reads the household's plan as it stands right now, so the dispatch hands that fact over in the window's place — never a blank, and never the review timeframe, which would imply a lookback this source doesn't have.

**Identity stays inside this pull**, the way a source with its own household search does: the subagent searches MoneyGuide by surname — households are stored surname first and the search matches the start of the name — and returns `IDENTITY MISMATCH` with what it saw if several match or the only match is a different household, or `NOTHING FOUND`, naming the surname it searched, if nothing matches at all.

Pull:
- Net worth — total, assets, liabilities
- Probability of success — only when the household has a plan
- Each goal — name, initial expense, start year — only when the household has a plan
- The plan's last-updated date, which dates the plan without saying what changed in it

Quote every figure exactly as MoneyGuide returns it: the output is prose and already rounded, so never recompute, re-derive or re-round it, and never fill a gap with a figure of your own.

**No plan on file** is a normal, informative answer from a working connector, not a degraded read: net worth still comes back and still goes in the doc, while probability of success and goals are marked not applicable for this household rather than left blank. An absent probability of success is never rendered as zero and never dropped silently — and never marked pending either, which would send the advisor chasing a connector problem instead of reading the connector's honest answer.

### 8. Portfolio analytics and risk — the portfolio analytics platform (for example BlackRock Advisor Center)

**This source runs on its own, after the parallel pull.** Every source above is dispatched as a read-only `source-extract` subagent, all in one message. This one can't be: it needs the holdings source 2, or source 3 where the custodian supplies the shared figures, returned, it can ask the advisor questions, and it can save a portfolio. A read-only subagent does none of those, and handing it this work returns `PARTIAL` with the analytics silently missing. So run it yourself, in this turn, once the pull is back; the only thing that ends your turn before it finishes is a question to the advisor: one of its own below, or the blocking question a conflict between sources raises (above) — the section already carries the reads that wait, the overlapping-systems read that holds for the book-of-record answer and an advisor-named research read held with it, and this one waits too.

**When it's there, it runs.** An advisor saying nothing is connected is not the check: look for the platform's tools anyway, as above, before asking about a save or saying none was made. If they're there, the analytics are part of this pass — not an offer. When they need a new saved portfolio, the one thing they wait on is the advisor's agreement to that save (below). If it isn't connected, omit this source and everything below it entirely: no "pending", no gap line, and the rest of the doc is unaffected. And never compute its figures in their place: without it, no volatility, stress, scenario or risk-driver figure appears that you worked out yourself — not from assumed sensitivities, asset-class rules of thumb or the holdings themselves, and not as a substitute table. A figure another connected system returns itself can be quoted, attributed to that system and paired with its reference. This is additive colour on top of source 2's own performance and drift figures, never a replacement for them.

**Look for a saved portfolio before building one.** The analytics read a *saved* portfolio, and the advisor may already have one — their own, or an earlier prep's. List the advisor's saved portfolios and saved households before creating anything, and keep the two straight when reporting them: they return different kinds of subject, and a portfolio whose *name* contains "Household" is still a portfolio. Both list saved objects only — accounts synced from the custodian never appear — so an empty result means nothing has been saved for this household, not that the household is unknown. Advisors name these themselves, so match the way an advisor would rather than by exact string: "Henderson Family", "Hendersons Q2 60/40" and "Henderson Family — Pre-Meeting 2026-06-24" are all candidates for the Hendersons. A saved one whose name isn't this household's is never used without asking, whatever it holds, since another client on the same model can hold the same funds: at most it is a candidate in the question below.

**Ask which to use only when there is a real choice.** Several plausible candidates, or one that predates the review period → show each by **name and the date it carries**, since that pairing is what lets an advisor recognise their own work, and ask whether to analyze one of them, save a new one from today's holdings, or leave the analytics out. Give them the trade-off in a line, before the options: a saved portfolio is a point-in-time artifact answering *how this looked then*, today's holdings answer *how it looks now*. Word the new option as the save it is, and end on the no: *"…, save today's holdings to your [platform] library as "[name]" (I can't delete it afterwards, and picking this is your OK to save it), or leave the analytics out of this prep?"*, so an advisor who picks the save has agreed to it, knows it, and isn't asked again. That option is then the save request (below), and the question names every answer, the no included, so no second request for the same save goes beside it. **This is a data question** — a fact only the advisor holds, asked once. Exactly one current match → say which one you're using and carry on: nothing is saved, so nothing is asked. Nothing saved → build one, once the advisor agrees to the save (below).

**They pick a saved one → read it before analyzing it.** Read the chosen portfolio by its id, so the doc can say what it holds and as of when; never analyze a portfolio you haven't read back. Analyze its holdings exactly as they stand — don't re-key today's positions into it, which would overwrite the artifact. Cite the analytics to that portfolio and its date rather than to source 2's current holdings, and name it in Portfolio Review so the advisor knows which one the figures came from. Then reconcile: "figures computed on" names every account and position the saved portfolio leaves out, including positions excluded when it was built, so it adds up to the household total, and the stress test carries the same caveat.

**Building a new one → save it dated, and never write over an earlier one.** The saved portfolio is the ground truth this prep's figures were computed against. This platform is not a system of record and its portfolios are point-in-time artifacts by design, so one accumulating per prep is intended behaviour, not mess to clean up. Build it as a saved household under `"{Household Name} — Pre-Meeting {YYYY-MM-DD}"`: the household so the advisor can find it, the skill so they know what produced it, the date so it stays the record of this prep. Names must be unique among the advisor's saved portfolios and households, compared trimmed and case-sensitively, so a second run the same day takes a short distinguishing suffix rather than overwriting.

**Never save a portfolio built on positions the advisor didn't supply.** Source 2's holdings, source 3's where the custodian supplies the shared figures, or an upload or paste the advisor gave, are the only book this write may carry — with a proxy or exclusion the advisor named for a position that wouldn't resolve. No stand-in, sample or illustrative positions, under this household's name or any other, however clearly they are labelled. With no holdings of the household's own in hand there is nothing to build from: omit this source the way an unconnected platform is omitted, and say so.

Build fresh rather than cloning a previous prep. A clone carries account structure forward, but the next step re-keys today's holdings and re-resolves every position anyway — so cloning costs a clone, a rename and an update where a create costs one call, and the clone tools generate their own names, making the dated name a second write regardless.

**Ask before the first save, once per conversation, and save only with the advisor's agreement.** A saved portfolio stays in the advisor's library, because this plugin has no tool that deletes one, so like every other write in this plugin it waits for their agreement. Ask it plainly, with the household, the platform and the name filled in, so they can see exactly what they are agreeing to and answer with a word: *"Nothing is saved for [household] in your [platform] library, so to run its risk and stress-test analytics I need to save these holdings there as "[name]", and I can't delete it afterwards — OK to save it, or should I leave the analytics out?"* It says what you would save, where, under what name, why, that it stays, and both answers, the no included. Keep it short enough to read and answer at a glance, because this is a permanent write in their library. Saying you are about to save is not asking. Ask as late as you can while still before the save: once the saved-portfolio listing and the security search below are back, in the same message as any question still open then, such as a proxy or exclusion for a position that wouldn't resolve, with this line last so that a bare "yes" plainly answers it. Where the which-to-use question above is open, its new-save option is this request in the sentence's place. End the message on the request, or on the which-to-use question where it takes the request's place, with nothing after it. Then end your turn; the save, the analytics and the document follow their answer. Ask once per conversation, not once per save: once the advisor has agreed in this conversation, every later save in it goes ahead without asking, and the close still names each one.

**What counts as agreement** is the advisor's own words, in this conversation, agreeing to a save in the platform: a yes to this line, picking the new-save option above, agreement given the same way in /portfolio-rebalance-review earlier in this conversation (accepting its current-against-proposed comparison included), or saying it unprompted ("save whatever Advisor Center needs"). A yes with a condition you can meet, such as a proxy or an exclusion, is agreement to the save with that condition. A yes on a condition you can't meet, such as deleting it afterwards, is not agreement: say in a line that you can't, and go on as below. Asking for the prep, a "go ahead" before you asked that doesn't mention saving, asking for risk or stress figures before being told they need a save, and a standing instruction in their settings are not agreement, so ask. A run that saves nothing asks nothing: one that analyses a portfolio already saved, one where the platform isn't connected, one with no holdings to build from, or one whose security search failed (below).

**Without agreement, nothing is saved and the analytics don't run.** That covers a no, and a reply that answers the other questions in the message and passes over the save: asking again would be a second request, so go on exactly as for a no. Write the document without the analytics, left out exactly as when the platform isn't connected: no "pending", no gap line, no figure computed in their place, and no further reads on the menu. Nothing in the document says they were left out or why — not the Data Note, not the Executive Summary, not Portfolio Review — because a line about them tells whoever reads the doc that something is still owed when nothing is. The one place that says why the analytics are missing is the close, in one line, in chat: the document stays silent about them, so that line is how the advisor learns they run only on a saved portfolio and what saying yes would do. Don't ask again in this conversation, here or in the other skill. If the advisor then asks for them, or says yes after all, that is their agreement, because the close has told them what the analytics need: save, run them, and fold them into the file already written, the way an accepted further read is.

**Re-key today's holdings into the portfolio you are building** — the new-portfolio branch only. Resolve every position through the platform's security search first, passing the whole set in **one batched call** rather than one call per ticker. **If the search itself fails** — the platform refuses it, or answers with an error in place of the resolutions — no position can be keyed, so there is nothing to build and no save to ask for: don't ask it, not even as an offer that waits for the search to work, and go on as for a write that fails (below), with the close naming the failed search as the reason the analytics are out of this prep. A `unique` resolution proceeds by its CUSIP. An `ambiguous` or `none` resolution is never guessed and never silently dropped: offer the advisor a proxy security they name or explicit exclusion, with the portfolio total visibly adjusted down by that position's value, and say which you're proceeding with. That's the second data question here; when the save still waits on the advisor's agreement, ask both in one message, the save line last (above). **However many positions come back `ambiguous` or `none`, that is one question, not one per position, and never a reason to skip the analytics.** List them together, each with its value, say what they total, and let the advisor answer for all of them at once — "leave them all out" is a complete answer — or name a proxy for any of them. Then run the analytics on the rest. Leaving positions out, with the total visibly adjusted and each one named in the Data Note, is how this pass handles them, not a partial or made-up book. **Being asked to pick the proxy is not the advisor naming one.** "You choose" authorizes a substitution without making it, and which security stands in for another is a selection judgment this skill doesn't make — the proxy sets the base every risk, scenario and concentration figure in Portfolio Review is read against. Put the choice back: what the security search returned, what each candidate is, and that excluding the position is an answer needing no pick. Pressed again, say that plainly and ask again. Until the advisor names a security or excludes it the position stays unresolved — a proxy you picked is not one they named, however the invitation was worded. Build the payload as the platform's own tool documents it — positions identified by 9-character CUSIP, weights as fractions summing to 1.0 against a per-account value, and weights or market values within an account but never both.

**If the write fails, say so — never reshape the holdings to make it succeed.** Analytics platforms constrain what they'll accept — concentration limits, minimum holdings, identifier formats — and a household's real positions may simply not fit. Never drop a position, merge holdings, substitute a proxy the advisor didn't name, or adjust a weight to get past a rejection. Report it in Portfolio Review with whatever the platform said about why, skip the analytics for this prep, and keep source 2's own performance and drift data, which never had these constraints. Don't restate the platform's limits here: it enforces them, it changes them, and a copy can only drift toward being wrong. If the platform rejects one account rather than the whole household, offer to leave that account out — with the total visibly adjusted, the same choice as an unresolved position — and analyze the rest. The advisor's call; never reshape the account itself.

**Run the analytics** once the saved portfolio exists: the platform's allocation, risk and scenario reads and its fund-health read. Read every result the way @${CLAUDE_PLUGIN_ROOT}/partials/rules/platform-analytics.md says, and fund health the way @${CLAUDE_PLUGIN_ROOT}/partials/rules/fund-health.md says. **Then benchmark the risk read to the closest model the allocation read returns**, which is what turns an allocation difference into its impact: the benchmarked call returns tracking error and the active contribution behind it.

**Fold, don't append.** These results become content *inside* Portfolio Review as three separately labelled, independently omittable pieces — **Volatility & risk drivers**, **Stress test impact** and **Allocation vs. closest model** — never a trailing section of their own. A read that didn't come back is omitted on its own without dragging the other two out. Fund-health ideas and risk flags fold into Talking Points as plain-English points.

### 9. The research platform (for example Capital Group)

**This source is an asset manager's published research, read for a topic, never for the household.** It is read by the `claude-for-financial-advisors:research-read` subagent, never by you and never by a `source-extract`: the subagent is handed the topics and the platform's tool names and nothing about the client, so it writes each topic's findings, citations and links, and you place what it returns. It does not wait on source 8's save.

**When it isn't connected, it is left out entirely.** Look for its tools the way Data Gathering says, by the system's own name (for example "Capital Group"). When they are not there, the platform appears nowhere in the doc: not on the Data Note's Sources line, not as a "— pending" or gap line, not as an action item to find, source or add research, and no line says research is missing. Nothing is pasted or uploaded in its place. An advisor-named topic still goes in the doc as a talking point written from the household's own sources and the advisor's question. If the advisor named a topic, say once, in chat, that this is where a research platform such as Capital Group's would be read and none is connected. If they have already said they don't have it, don't raise it.

**Which topics: up to three a run, the advisor's first, searched without asking.** A topic is a market, economic, sector, portfolio-construction or planning subject this meeting will turn on.

- **A topic the advisor named for this meeting** is dispatched in the same message as the parallel pull, once identity is confirmed. While a book-of-record question is open, it waits for the answer and goes out with the overlapping reads. If they named more than three, dispatch the first three and say in chat which you left.
- **A topic the pull found**: one that meeting notes, CRM notes or correspondence name as something this meeting will turn on, never one worked out from a figure. Once the pull is back, dispatch as many as the three leave room for, in a second dispatch, before the doc is written.
- A topic past the three is offered in the close (Output); a yes dispatches it and folds the entry into the file already written.

No topic → this source is not read, and it does not appear in the doc.

**The dispatch** hands over: the platform's name; every tool name you found for it, exactly as written; the topics, each as the subject alone, in plain words, with no household or account name, holding, balance, age or anything else about the client; and any content type, collection, author or period the advisor asked for. If more than one connection to the platform is found (for example a production and a sandbox connector), hand over one connection's tools: the one the advisor names, otherwise the first you found, and say in chat which.

**Place what it returns, as it wrote it.** Each research read returns Entries and Sources. Its entries are the doc's research block (Assemble, item 7), placed in the order the topics were searched, with the read's wording, citations and links unchanged: don't summarize, merge, reword or add to them, and add no "not a recommendation" line. Its Sources lines go under the Data Note's **Sources and as-of** line, one per piece, as written. Its `notes` are for you, not the doc. A research dispatch that errors, is refused at the concurrent-subagent limit, hasn't come back, or returns `CANNOT CALL` is dispatched once more, with the tool names corrected where they were the fault; a second failure leaves the block out and says why in chat. This is the exception to finishing a failed read inline (Data Gathering): you never read the platform yourself. This source never stands in for a CRM fact, a portfolio figure, a plan value or a meeting note.

## Assemble the Prep Doc

Read `templates/pre-meeting-template.md` in this skill's folder before you write the doc. It is the document skeleton: keep its section headings and line labels as written. Fill every section; where data was unavailable, mark it "— pending [connector]" rather than leaving blanks silently — except a source that was searched and held nothing, which says so instead (Data Gathering above), and sources 3 and 9, which are never marked pending: when either was not read, it is omitted and nothing in the doc mentions it (source 3, source 9).

**Where a source said where its answer came from, the doc keeps it**, so the advisor, or anyone reviewing the doc, can check a figure against the system that gave it. A citation a read returned after a value stays beside that figure, or in a numbered note under the table that the figure points to, and is never moved to another figure or dropped. It always names the system it came from and keeps its citation id and page, so a reader can tell which system to check the figure against, and where: carry it in the form the read gave it, add the system's name where that form lacks it, and shorten nothing in it but the document's name. Each link a read returned under `sources:` goes whole beside that system's name in the Data Note's **Sources and as-of** line, whatever the read's status. That line is the doc's one place for the link: never repeated on a line that cites the system, the held-away alts line included, and never a list of links of its own. The exception is the research platform's entries (source 9): their links stay where the research read put them, an article's title linked to its `source_url` and a chart's "View the chart" link beside the point it supports, and the read's Sources lines go under the Data Note's Sources and as-of line, one per piece, as returned. When the advisor asks to see the source behind a citation a read returned, list `${CLAUDE_PLUGIN_ROOT}/providers/`, and if it holds a folder named for that system, read every file in it and follow what it says about showing a cited source. That is the advisor's request, not a read, and adds nothing to the doc. With no such folder, or nothing in it about showing a source, say you can't open the source from here, and give the citation and the link as the doc carries them.

**No figure goes in bare, anywhere in the doc.** Pair each risk, scenario, drift, allocation or concentration figure with the household's own reference — its IPS band, its assigned model's risk profile, or a stated tolerance this run already pulled from meeting notes — and frame it strictly as within or outside that reference, never as good or bad. With none of the three on file, say "no stated reference on file" rather than inventing one or dropping the figure.

The doc opens with two unnumbered sections, the same pair /portfolio-rebalance-review's drift analysis opens with:

- **Executive Summary** — two or three sentences for the advisor to read before walking in: where the household stands and what the meeting is likely to turn on, each risk, drift, allocation or concentration figure framed within or outside the reference the Data Note names and never as good or bad, or "no stated reference on file" where there is none. No call on whether the portfolio suits the household. This is the same summary the chat reply opens with, not a second one written for chat.
- **Data Note** — provenance for everything below: the sources and their as-of dates, which saved portfolio the analytics ran on when they ran (and nothing about them when they didn't), the research read's Sources lines when source 9 ran, as returned (and nothing about it when it didn't), the total the figures are computed on and the positions it excludes, and the reference named once in the form every figure that carries one reuses, the Executive Summary included. A fee-basis line only when a read carrying the analytics platform's own advisory-fee assumption is included.

Then the numbered sections, in order:
1. **Client Snapshot** — household, AUM, tenure, risk profile. A row whose value no source returned — tenure, last review date, risk profile — reads "— pending [connector]", never a figure or profile inferred from the holdings.
2. **Relationship Signals** — client concerns/sentiment, life events, upcoming personal dates (birthdays, anniversaries, milestones), proactive talking points — each signal cited to its source
3. **Since We Last Met** — open action items from last meeting with assignee and status (mark "unknown — pending CRM" unless the CRM's own task list confirms done; never infer "done" from a meeting-notes source that doesn't report completion), notable correspondence
4. **Portfolio Review** — performance vs. benchmark table, top contributors/detractors, holdings, allocation drift table, cash and flows, gains. Returns, benchmark returns, targets and current weights are quoted as the source returned them, and the +/- and Drift cells are the difference of the two quoted figures beside them — nothing else in these tables is derived. The performance table's fee basis, net or gross, is the one the source stated, or reads "— basis not stated by [connector]". A figure the source didn't return reads "— pending [connector]", and so does any +/- or Drift cell that needs it: never a return you estimated, and never a blank that reads as zero. When source 8 ran, its output lands here too: a short **Current positioning** summary — geography within the sleeves, sector or sub-asset class within each — as the bridge from the allocation data to the analytics, then the three analytics reads folded in as separately labelled, independently omittable lines, each paired with the reference the Data Note names. A further read the advisor accepts afterwards is folded in here later by revising this file, and its absence is never a gap. This section stays a meeting summary: close it with one line offering to run /portfolio-rebalance-review for the full picture — a full drift analysis, rebalancing options, tax-aware trades, a rationale memo — rather than deepening this section inline. **If the portfolio trailed its benchmark, that goes first** — in these tables and at the top of Talking Points, with an honest explanation, not buried; advisors lose trust by dodging it.
5. **Planning Opportunities** — proactive items: rebalancing, tax-loss harvesting, Roth conversion, RMD/QCD planning, 529 funding, beneficiary review, insurance gaps. Check the household's key dates (Data Gathering, source 1) against the milestone triggers: turning 50 (catch-up contributions), 59½ (penalty-free withdrawals), 62-70 (Social Security), 65 (Medicare), the RMD age (the CRM's where it gives one, otherwise by birth year: 73 for 1951-1959, 75 for 1960 or later, and a member born before 1951 has already reached it) — a household member at or approaching one is an opportunity to list here. The look-back's figures (source 4) go here too, under their tax year, as the estate platform reported them.
6. **Proposed Agenda** — a 30-45 minute agenda with time boxes. A platform's flag (fund health, a risk flag) can be an agenda item, worded as something to discuss — never as a move on the holding (review, swap, trim, sell) — and marked †, with one line under the agenda: *† flagged by [platform] for discussion; not a recommendation*.
7. **Talking Points & Anticipated Questions** — 3-5 talking points in plain English (portfolio/market-facing — personal talking points live in Relationship Signals); firm-level Insights/trends when available; likely client questions (especially about underperformance or markets) with suggested framing. Underperformance leads this section when there is any (item 4). A platform's flag or fund idea goes in the same way as on the agenda — worded as something to discuss, never as a move on the holding (review, swap, trim, sell), marked †, with the same one line under the section. Source 9's block leads this section, below only an underperformance point: headed "Research platform — [provider] — For discussion", then the research reads' entries exactly as returned (source 9). **Outside content comes only from a connected, vetted provider** (for example Capital Group or BlackRock) and is cited to what that provider returned in this run; never an article, outlet, analyst note, study or link from a web search you ran on your own or from memory (a search the advisor asked for is the advisor's, and goes where they said: Data Gathering, the first paragraph), because unverified content that sways a client's decision is a liability a vetted provider's is not. With no such provider connected, a market topic is a plain-English discussion point with no outside source, and if the advisor asked for articles, that is a request for a search (Data Gathering, the first paragraph): search as they asked, and say plainly in chat that no vetted research provider is connected, so what came back is from the web and not vetted. That is one line, shared with the one source 9 gives when a topic was also named, never a second one.
8. **Action Items (draft — confirm in meeting)** — pre-drafted next steps to confirm in the meeting. An owner or due date nobody has set reads "— confirm in meeting", never a name or date you assigned. No item is to find, source or add research when source 9 was not read (source 9). A platform's flag goes in the same way as on the agenda — worded as a discussion, marked †, with the same one line under the table.

This skill never computes or invents a plan probability, funded status, or Monte Carlo result — MoneyGuide's own net worth, probability of success and goals go under Planning Opportunities as color, quoted exactly as they came back, never as a plan section of their own.

**Where the custodian's data goes** (source 3). Whenever the custodian is connected, Since We Last Met gets its open account alerts, under the template's **Open account alerts** label. Portfolio Review's **Cash & flows** line gets its scheduled transfers, under the template's **Scheduled transfers** label. Where the custodian supplies the shared figures, more of its data goes in:
- Client Snapshot gets the household's accounts and AUM. Keep the template's Total AUM label, and say beside the figure that it covers the custodian's accounts only. A partial total must never read as the household's.
- Portfolio Review gets holdings, cash, gains and large flows.
- Planning Opportunities gets tax-loss harvesting candidates from the positions with unrealized losses. It gets distribution activity only. A custodian reports no RMD status, so RMD status still comes from the CRM or the advisor.

The custodian supplies no performance vs. benchmark and no drift. With no portfolio platform connected, those read "— pending [portfolio platform]".

## Output

- **Write the doc in the advisor's voice, or in none.** Other people may read it without this conversation around it, and the advisor may screen-share parts — so Claude never appears in it as "I", "me" or "my". That holds for the whole file, talking points included, and for a doc that never reaches the client. The close below is a chat message rather than part of the document, so it isn't covered. Keep the language client-friendly throughout, for the same reason. If the doc or any excerpt will be shared with the client, recommend running those excerpts through **/compliance** first. The file carries client data, so it holds what this meeting needs and nothing more.
- **Summary-First Convention: open the reply with the file's Executive Summary** — the same one, not a second written for chat. Then stop. The tables stay in the file; don't walk the advisor through what they can read.
- **Then the directions, the research offer and the export question, as one closing set with nothing between them.** The directions are source 8's four further reads — thematic and factor exposure, concentration and flagged issues, a peer or model comparison, a wealth projection — named plainly so the advisor can take none, one or several; alongside them, any topic past the three source 9 searched, whether the advisor named it or the pull found it, each named as research it can add (only when a research platform is connected; nothing to offer, and this isn't on the menu) — and the option to convert to .docx or .pdf (via the docx skill) or to make the doc longer or shorter. **Each further read is the platform's own read that returns it:** a peer or model comparison is against the closest-model match the allocation read returns, or a model the advisor names; a wealth projection is reported as percentile bands simulated from forward assumptions, labeled as a hypothetical range and never as a forecast or a plan result — the planning platform's probability of success, where there is one, stays its own figure. If the platform has no read that returns it, say so and leave it out. Never replace it with a read of your own. **Only offer what this run can actually deliver:** no analytics platform, or no saved portfolio, and the further reads aren't on the menu at all rather than offered and then withdrawn. Don't create .docx or .pdf unless asked — markdown is the first-pass deliverable and the heavy formats are materially slower. A converted file keeps each research-platform article's title as a link to its `source_url`, as the markdown has it.
- **Run only what they accept**, folding each result into the file already written — Portfolio Review's Further reads block, or Talking Points where it belongs there, accepted research topics included — never a second document and never a trailing section. They decline or don't answer → the doc stands as written, and nothing is marked pending.
- **Confirm what a converted document should cover** before generating it — the latest analysis only, or everything in this session. Ask once, and only where there's real ambiguity.
- **Say what you wrote, just before that set.** If this run created or renamed anything in a connected system — the saved portfolio in the analytics platform is the usual one, and often the only one — list it plainly, one short line per write, in the advisor's language rather than the tool's: *"Along the way, in order to generate these materials, I created the Henderson Family — Pre-Meeting 2026-09-25 portfolio for you in [system]."* Name what it's called and where it lives so the advisor can find it later; this plugin has no tool that deletes it. Say it unprompted, only for writes that actually happened, and never soften it into asking whether that was alright. It is a report, not a request. A system that isn't connected is named in the close only where the pull line named it, so the custodian never is. The one exception is source 9's line, said once when the advisor named a topic and no research platform is connected (source 9): it goes here. When the analytics waited on a save the advisor didn't agree to, nothing was saved. Say this line verbatim in place of the write report: *"[platform]'s risk and stress-test analytics aren't in this prep: they run only on a saved portfolio, and nothing was saved there without your OK."* When the platform's security search failed (source 8), nothing could be keyed or saved. Say this line verbatim in place of the write report: *"[platform]'s risk and stress-test analytics aren't in this prep: its security search failed, so no position could be keyed and nothing was saved."* Either line is the whole of it: no invitation to reconsider, and no offer of anything that reads a saved portfolio.

## Out of Scope

- **No trade execution.** This skill never places, stages, or confirms a trade.
- **No sending to the client.** The prep doc is for the advisor; sharing it is the advisor's call, through their normal workflow.
- **No inventing plan probabilities or performance.** See "Assemble the Prep Doc" above.
- **No stand-in holdings.** No portfolio is saved to the analytics platform on positions the advisor didn't supply, and a proxy for a position that wouldn't resolve is never Claude's own pick — being asked to choose one is not the advisor naming it (Data Gathering, source 8).
- **No legal advice.** Estate/tax findings are flagged for the advisor (and the household's attorney/CPA where relevant) to evaluate, not acted on here.
- **No unvetted outside sources.** Nothing in the doc is drawn from a web search you chose to run or from memory; outside content comes only from a connected, vetted provider (Data Gathering, the first paragraph; Assemble, item 7).
- **No client data to the research platform, and no research standing in for client data.** A query is the topic alone. A finding never fills a missing household, portfolio, plan, or meeting fact, and never becomes a recommendation (source 9).

## Important Notes

A summary; each rule is stated in the step it governs.

- **No question asks permission to gather, and nothing is saved without the advisor's agreement** — the questions before the document is written ask for facts only the advisor holds, and the advisor is asked to agree to two things only, source 8's save, asked once per conversation, plainly, before the first save and in the same message as any data question still open, and a report run on a report-only portfolio system (source 2); without agreement the document is written without the analytics (Data Gathering, source 8).
- **Outside content only from a connected, vetted provider** — never from a web search you chose to run, a fetched link or recall (one the advisor asks for is theirs); with none connected, no outside source at all (Data Gathering, the first paragraph; Assemble, item 7).
- **Source 9 is the research platform** (for example Capital Group), read by the `research-read` subagent — up to three topics, the topic alone in each dispatch, its entries placed first in Talking Points as returned; no topic, or no connector, and the doc says nothing about it.
- **Report the writes in the close** — anything created or renamed in a connected system is named in plain English at the end, a report, not a second request (Output).
- **Claude never appears in the document in the first person** (Output).
- **Underperformance goes first, not buried** (Assemble, items 4 and 7).
- **Never a saved portfolio built on positions the advisor didn't supply** (Data Gathering, source 8).
- Never fabricate performance numbers, plan probabilities, or client details. If a source is unavailable and the advisor can't provide data, show the section as pending (Assemble the Prep Doc).
- Flag compliance-sensitive content: if the prep doc will be shared with the client, recommend running client-facing excerpts through **/compliance** (Output).
- Watch for milestone triggers in the data (Assemble, item 5).
- Treat all client data as confidential; only include what's needed for this meeting (Output).
