# [Client Household Name] — [Timeframe] Review Prep
**Meeting:** [date / time / location or Zoom] · **Prepared:** [date] · **Advisor:** [name]

---

## Executive Summary
[Two or three sentences for the advisor to read before walking in: where the household stands, the one or two things that will shape the conversation, and anything already awaiting a decision — an open client request, a commitment the advisor made. Each figure within or outside the reference the Data Note names, never good or bad, or "no stated reference on file" where there is none. No suitability call, and nothing here the sections below don't support.]

## Data Note
- **Sources and as-of:** [each system read, the as-of date it states, and any source link its read returned; when source 9 ran, the research read's Sources lines under this one, one per piece, as returned, each with its link where it has one — and nothing about source 9 when it didn't] *(a "— pending" marker anywhere in this doc names only a system this prep reads: with no custodian connected, never the custodian)*
- **Analytics subject:** [the saved portfolio the analytics ran on — name and date — or "built from today's holdings". Omit when no analytics ran.]
- **Figures computed on:** [$ total, and what it excludes — any position proxied or left out at the advisor's direction, named, with its value. An account outside the confirmed set is not an exclusion. Never name it here. Omit when nothing was excluded.]
- **Reference:** [IPS dated [date] | assigned model [name], as of [date] | stated tolerance captured by [the meeting-intelligence tool] | no stated reference on file] — *every figure that carries a reference, the Executive Summary included, names it in exactly this form.*
- **Fee basis:** [only when a read carrying the analytics platform's own advisory-fee assumption is included — say what that assumption is and how it differs from the performance below. Omit otherwise.]

## 1. Client Snapshot
| | |
|---|---|
| Household | [names, ages] |
| Client since | [year] · Last review: [date] |
| Total AUM | $[X] across [N] accounts |
| Accounts | [each by masked number: registration type, title and date opened, per [source]] |
| Risk profile / IPS target | [e.g., Moderate Growth — 70/30] |

## 2. Relationship Signals
**Concerns:** [anything suggesting concern or dissatisfaction — or "none noted"] (source: [meeting date/ID from the meeting-intelligence tool, or CRM field])

**Life events / upcoming personal dates:** [birthdays, anniversaries, family milestones, health, job change, home purchase — or "none noted"] (source: [...])

**Proactive talking points (personal):** [e.g., "kid swimming for Stanford — ask about the meet"] (source: [...])

## 3. Since We Last Met
**Open action items from last meeting:**

| Action | Assignee | Status |
|---|---|---|
| [item] | [advisor / client] | [unknown — pending CRM, unless CRM confirms done] |

**Notable correspondence (last [timeframe-appropriate window]):**
- [date] — [summary; any open request]

**Open account alerts:** [alerts needing a reply or marked urgent, per [custodian], with masked account number] · *(no custodian connected → omit this line, never "pending")*

## 4. Portfolio Review
**Performance ([net of fees | gross of fees], as the platform reports it):**

| | QTD | YTD | 1-Yr | 3-Yr | Since Inception |
|---|---|---|---|---|---|
| Household | | | | | |
| Blended benchmark | | | | | |
| +/- | | | | | |

**Drivers:** Top contributors: [ ] · Top detractors: [ ]

**Holdings:** [positions by account, with market value and share of the account, per [source]]

**Allocation vs. target:**

| Asset Class | Target | Current | Drift | Note |
|---|---|---|---|---|
| | | | | |

**Cash & flows:** [cash %, large deposits/withdrawals this period] · **Scheduled transfers:** [recurring and upcoming, per [custodian]] *(no custodian connected → omit "Scheduled transfers", never "pending")*

**Gains:** [unrealized gain/loss by account, and realized gain/loss for the period, per [source]]

**Alts held away:** [N positions for [household], per [alts platform] · [the platform's own total, as of [date(s)], where it gave one] · upcoming capital calls: [each with amount and due date, as returned | not available from [alts platform], in its own words where it gave any] — not in AUM/drift above; see /alts-brief] · nothing found: [Nothing found in [alts platform] for [household] — searched [what the read reports it searched] | for a count of none: asked [what you asked the read for]] · check failed: [not checked — run /alts-brief if the household holds alts] · *(no alts platform read in this check → omit this line entirely. A platform whose holdings this doc already reads, Addepar as source 2 for example, is not an alts read, and its alternative positions stay in Holdings. Never write "pending" or a sentence saying no platform is connected.)*

**Current positioning:** *(omit this line when no analytics ran, whether the platform isn't connected or the advisor declined the save — never "pending", and never a line saying it wasn't run)* [a short summary, not a table — geography read within the sleeves, and sector or sub-asset class within each sleeve. The bridge between the allocation data above and the analytics below.]

**Portfolio analytics:** *(each line omitted independently when that read is unavailable; omit the block when no analytics ran — never "pending")*
- *Volatility & risk drivers:* [what the read returned] — [within/outside] the [reference, exactly as the Data Note names it]
- *Stress test impact:* [worst first, ranked against the benchmark where one was named — hypothetical shocks on current holdings, not a forecast] — [within/outside] the [reference]
- *Allocation vs. closest model:* [the platform's nearest match — name, equity split, risk profile, link. Its match, not a judgment that the household's split is right.]

**Further reads:** *(added by revision only if the advisor asked for them; omit entirely otherwise)*
- *Thematic / factor exposure:* [what the read returned]
- *Concentration & flagged issues:* [what the read returned]
- *Peer / model comparison:* [what it compared against, and over what window]
- *Wealth projection:* [the platform's percentile bands, nominal and real, over its horizon — a hypothetical range simulated from forward assumptions, not a forecast or a plan result]

## 5. Planning Opportunities
- [ ] Rebalance: [drift against the reference, per the portfolio platform — for discussion]
- [ ] Tax-loss harvesting: [positions with unrealized losses the portfolio platform or custodian returned — for discussion]
- [ ] Roth conversion: [what the data shows, e.g. an income change noted in the CRM — worth modelling]
- [ ] RMD / QCD planning: [if applicable]
- [ ] 529 funding: [status / opportunity]
- [ ] Beneficiary & estate doc review: [documents uploaded in this period, tax returns included, per the estate platform]
- [ ] Insurance / liability gaps: [notes]

**Plan snapshot** ([planning platform], plan last updated [date]): Net worth $[total] — $[assets] assets, $[liabilities] liabilities · Probability of success [X.X]% · Goals: [name — $[initial expense], starting [year]]

*(Figures exactly as the planning platform returned them, never recomputed. No plan on file → net worth only; probability of success and goals read "not applicable — no plan on file", never 0% and never left out.)*

**Tax snapshot** ([estate platform], tax year [YYYY]): Filing status [ ] · AGI $[X] · Taxable income $[X] · Federal tax $[X] · State tax $[X] · Capital gains $[X] · Dividends $[X] · Deductions $[X] · Brackets: [federal and state, as the platform returned them]

## 6. Proposed Agenda ([30–45] min)
1. Welcome & life updates — 5 min
2. Markets in plain English — 5 min
3. Your portfolio: performance & positioning — 10 min
4. Planning opportunities — 10 min
5. Open discussion items — 5 min
6. Action items & next meeting — 5 min

## 7. Talking Points & Anticipated Questions
**Underperformance** *(only when the portfolio trailed its benchmark — item 4; omit otherwise)*: [honest explanation]

**Research platform — [provider] — For discussion** *(source 9; leads this section below only the underperformance point; one entry per topic searched; omit the whole block when this source was not read, and then write nothing about research anywhere in the doc: an advisor-named topic is a talking point below, from the household's own sources, with no line saying research is missing)*
[The research reads' entries, exactly as returned, in the order the topics were searched — source 9.]

*(the read's Sources lines go under the Data Note's Sources and as-of line, not here)*

**Talking points:**
1. [plain-English point]

*(Personal/relationship talking points live in Relationship Signals above — don't repeat them here.)*

**Firm insights / trends (if available):** [firm-wide trending topics, sentiment, referral opportunities — separate from this household's own "what changed"]

**Likely questions & framing:**
- *"[Anticipated question]"* → [suggested honest framing]
*† flagged by [platform] for discussion; not a recommendation* *(only when a line in this section is marked †)*

## 8. Action Items (draft — confirm in meeting)
*(no item to find, source or add research when source 9 was not read)*
| # | Action | Owner | Due |
|---|---|---|---|
| 1 | | | |

---
*Prepared with Claude for Financial Advisors. For internal use; run client-facing excerpts through /compliance before sharing.*
